# Finance & Accounting Plugin

A finance and accounting plugin primarily designed for [Cowork](https://claude.com/product/cowork), Anthropic's agentic desktop application — though it also works in Claude Code. Supports month-end close, journal entry preparation, account reconciliation, financial statement generation, variance analysis, and SOX audit support.

> **Important**: This plugin assists with finance and accounting workflows but does not provide financial, tax, or audit advice. All outputs should be reviewed by qualified financial professionals before use in financial reporting, regulatory filings, or audit documentation.

## Installation

```bash
claude plugin marketplace add anthropics/knowledge-work-plugins
claude plugin install finance@knowledge-work-plugins
```

## Commands

| Command | Description |
|---------|-------------|
| `/journal-entry` | Journal entry preparation — generate accruals, fixed asset entries, prepaids, payroll, and revenue entries with proper debits/credits and supporting detail |
| `/reconciliation` | Account reconciliation — compare GL balances to subledger, bank, or third-party balances and identify reconciling items |
| `/income-statement` | Income statement generation — produce P&L with period-over-period comparison and variance analysis |
| `/variance-analysis` | Variance/flux analysis — decompose variances into drivers with narrative explanations and waterfall analysis |
| `/sox-testing` | SOX compliance testing — generate sample selections, testing workpapers, and control assessments |

## Skills

| Skill | Description |
|-------|-------------|
| `journal-entry-prep` | JE preparation best practices, standard accrual types, supporting documentation requirements, and review workflows |
| `reconciliation` | Reconciliation methodology for GL-to-subledger, bank recs, and intercompany, with reconciling item categorization and aging |
| `financial-statements` | Income statement, balance sheet, and cash flow statement formats with GAAP presentation and flux analysis methodology |
| `variance-analysis` | Variance decomposition techniques (price/volume, rate/mix), materiality thresholds, narrative generation, and waterfall charts |
| `close-management` | Month-end close checklist, task sequencing, dependencies, status tracking, and common close activities by day |
| `audit-support` | SOX 404 control testing methodology, sample selection, documentation standards, and deficiency classification |

## Example Workflows

### Month-End Close

1. Run `/journal-entry ap-accrual 2024-12` to generate AP accrual entries
2. Run `/journal-entry prepaid 2024-12` to amortize prepaid expenses
3. Run `/journal-entry fixed-assets 2024-12` to book depreciation
4. Run `/reconciliation cash 2024-12` to reconcile bank accounts
5. Run `/reconciliation accounts-receivable 2024-12` to reconcile AR subledger
6. Run `/income-statement monthly 2024-12` to generate the P&L with flux analysis

### Variance Analysis

1. Run `/variance-analysis revenue 2024-Q4 vs 2024-Q3` to analyze revenue variances
2. Run `/variance-analysis opex 2024-12 vs budget` to investigate operating expense variances
3. Review the waterfall analysis and provide context on unexplained variances

### SOX Testing

1. Run `/sox-testing revenue-recognition 2024-Q4` to generate revenue control testing workpapers
2. Run `/sox-testing procure-to-pay 2024-Q4` to test procurement controls
3. Review sample selections and document test results

## MCP Integration

> If you see unfamiliar placeholders or need to check which tools are connected, see [CONNECTORS.md](CONNECTORS.md).

This plugin works best when connected to your financial data sources via MCP servers. Add the relevant servers to your `.mcp.json`:

### ERP / Accounting System

Connect your ERP (e.g., NetSuite, SAP) MCP server to pull trial balances, subledger data, and journal entries automatically.

### Data Warehouse

Connect your data warehouse (e.g., Snowflake, BigQuery) MCP server to query financial data, run variance analysis, and pull historical comparisons.

### Spreadsheets

Connect spreadsheet tools (e.g., Google Sheets, Excel) for workpaper generation, reconciliation templates, and financial model updates.

### Analytics / BI

Connect your BI platform (e.g., Tableau, Looker) to pull dashboards, KPIs, and trend data for variance explanations.

> **Note:** Connect your ERP and data warehouse MCP servers to pull financial data automatically. Without these, you can paste data or upload files for analysis.

## Configuration

Add your data source MCP servers to the `mcpServers` section of `.mcp.json` in this plugin directory. The `recommendedCategories` field lists the types of integrations that enhance this plugin's capabilities:

- `erp-accounting` — ERP or accounting system for GL, subledger, and JE data
- `data-warehouse` — Data warehouse for financial queries and historical data
- `spreadsheets` — Spreadsheet tools for workpaper generation
- `analytics-bi` — BI tools for dashboards and KPI data
- `documents` — Document storage for policies, memos, and support
- `email` — Email for sending reports and requesting approvals
- `chat` — Team communication for close status updates and questions
